# Agent SDK Development Plugin

A comprehensive plugin for creating and verifying Claude Agent SDK applications in Python and TypeScript.

## Overview

The Agent SDK Development Plugin streamlines the entire lifecycle of building Agent SDK applications, from initial scaffolding to verification against best practices. It helps you quickly start new projects with the latest SDK versions and ensures your applications follow official documentation patterns.

## Features

### Command: `/new-sdk-app`

Interactive command that guides you through creating a new Claude Agent SDK application.

**What it does:**
- Asks clarifying questions about your project (language, name, agent type, starting point)
- Checks for and installs the latest SDK version
- Creates all necessary project files and configuration
- Sets up proper environment files (.env.example, .gitignore)
- Provides a working example tailored to your use case
- Runs type checking (TypeScript) or syntax validation (Python)
- Automatically verifies the setup using the appropriate verifier agent

**Usage:**
```bash
/new-sdk-app my-project-name
```

Or simply:
```bash
/new-sdk-app
```

The command will interactively ask you:
1. Language choice (TypeScript or Python)
2. Project name (if not provided)
3. Agent type (coding, business, custom)
4. Starting point (minimal, basic, or specific example)
5. Tooling preferences (npm/yarn/pnpm or pip/poetry)

**Example:**
```bash
/new-sdk-app customer-support-agent
# → Creates a new Agent SDK project for a customer support agent
# → Sets up TypeScript or Python environment
# → Installs latest SDK version
# → Verifies the setup automatically
```

### Agent: `agent-sdk-verifier-py`

Thoroughly verifies Python Agent SDK applications for correct setup and best practices.

**Verification checks:**
- SDK installation and version
- Python environment setup (requirements.txt, pyproject.toml)
- Correct SDK usage and patterns
- Agent initialization and configuration
- Environment and security (.env, API keys)
- Error handling and functionality
- Documentation completeness

**When to use:**
- After creating a new Python SDK project
- After modifying an existing Python SDK application
- Before deploying a Python SDK application

**Usage:**
The agent runs automatically after `/new-sdk-app` creates a Python project, or you can trigger it by asking:
```
"Verify my Python Agent SDK application"
"Check if my SDK app follows best practices"
```

**Output:**
Provides a comprehensive report with:
- Overall status (PASS / PASS WITH WARNINGS / FAIL)
- Critical issues that prevent functionality
- Warnings about suboptimal patterns
- List of passed checks
- Specific recommendations with SDK documentation references

### Agent: `agent-sdk-verifier-ts`

Thoroughly verifies TypeScript Agent SDK applications for correct setup and best practices.

**Verification checks:**
- SDK installation and version
- TypeScript configuration (tsconfig.json)
- Correct SDK usage and patterns
- Type safety and imports
- Agent initialization and configuration
- Environment and security (.env, API keys)
- Error handling and functionality
- Documentation completeness

**When to use:**
- After creating a new TypeScript SDK project
- After modifying an existing TypeScript SDK application
- Before deploying a TypeScript SDK application

**Usage:**
The agent runs automatically after `/new-sdk-app` creates a TypeScript project, or you can trigger it by asking:
```
"Verify my TypeScript Agent SDK application"
"Check if my SDK app follows best practices"
```

**Output:**
Provides a comprehensive report with:
- Overall status (PASS / PASS WITH WARNINGS / FAIL)
- Critical issues that prevent functionality
- Warnings about suboptimal patterns
- List of passed checks
- Specific recommendations with SDK documentation references

## Workflow Example

Here's a typical workflow using this plugin:

1. **Create a new project:**
```bash
/new-sdk-app code-reviewer-agent
```

2. **Answer the interactive questions:**
```
Language: TypeScript
Agent type: Coding agent (code review)
Starting point: Basic agent with common features
```

3. **Automatic verification:**
The command automatically runs `agent-sdk-verifier-ts` to ensure everything is correctly set up.

4. **Start developing:**
```bash
# Set your API key
echo "ANTHROPIC_API_KEY=your_key_here" > .env

# Run your agent
npm start
```

5. **Verify after changes:**
```
"Verify my SDK application"
```

## Installation

This plugin is included in the Claude Code repository. To use it:

1. Ensure Claude Code is installed
2. The plugin commands and agents are automatically available

## Best Practices

- **Always use the latest SDK version**: `/new-sdk-app` checks for and installs the latest version
- **Verify before deploying**: Run the verifier agent before deploying to production
- **Keep API keys secure**: Never commit `.env` files or hardcode API keys
- **Follow SDK documentation**: The verifier agents check against official patterns
- **Type check TypeScript projects**: Run `npx tsc --noEmit` regularly
- **Test your agents**: Create test cases for your agent's functionality

## Resources

- [Agent SDK Overview](https://docs.claude.com/en/api/agent-sdk/overview)
- [TypeScript SDK Reference](https://docs.claude.com/en/api/agent-sdk/typescript)
- [Python SDK Reference](https://docs.claude.com/en/api/agent-sdk/python)
- [Agent SDK Examples](https://docs.claude.com/en/api/agent-sdk/examples)

## Troubleshooting

### Type errors in TypeScript project

**Issue**: TypeScript project has type errors after creation

**Solution**:
- The `/new-sdk-app` command runs type checking automatically
- If errors persist, check that you're using the latest SDK version
- Verify your `tsconfig.json` matches SDK requirements

### Python import errors

**Issue**: Cannot import from `claude_agent_sdk`

**Solution**:
- Ensure you've installed dependencies: `pip install -r requirements.txt`
- Activate your virtual environment if using one
- Check that the SDK is installed: `pip show claude-agent-sdk`

### Verification fails with warnings

**Issue**: Verifier agent reports warnings

**Solution**:
- Review the specific warnings in the report
- Check the SDK documentation references provided
- Warnings don't prevent functionality but indicate areas for improvement

## Author

Ashwin Bhat (ashwin@anthropic.com)

## Version

1.0.1
